Code of conduct

San Francisco · London · Tokyo

All attendees, speakers, sponsors, and volunteers at Code with Claude ("Conference") must agree to abide by this Code of Conduct, which Anthropic will enforce throughout the Conference. We expect everyone to work together to help ensure a safe, inclusive, and productive environment for all participants.

Need help? Contact the Conference team at codewithclaude@regsvc.com or find a member of Conference staff at the registration desk. We’re here to help.

Our Commitment

Code with Claude is dedicated to providing a harassment-free and inclusive experience for everyone, regardless of gender, gender identity or expression, age, sexual orientation, disability or accessibility needs, physical appearance or body size, race, ethnicity, or national origin, native language, religion or lack thereof, technology choices or professional background, career stage or level of experience, or any other personal characteristic.

We do not tolerate harassment in any form. Sexual language and imagery is not appropriate for any Conference context, including talks, workshops, social events, and online channels associated with the Conference.

Unacceptable Behavior

  • The following behaviors are considered unacceptable at Code with Claude:
  • Offensive verbal or written comments related to any of the characteristics listed above
  • Lewd, sexually explicit, or obscene language, gestures, or imagery in public spaces
  • Deliberate intimidation, stalking, or following
  • Harassing photography or recording of any attendee without consent
  • Sustained disruption of sessions, workshops, or other Conference activities
  • Unwelcome physical contact or unwelcome sexual attention of any kind
  • Clothing or behavior that is provocative, offensive, or unsuitable for a professional environment
  • Destruction or vandalization of personal property, venue property, or Conference materials
  • Possession of any illegal substance
  • Possession of open alcohol containers outside designated areas, or being excessively intoxicated
  • Smoking or vaping in areas not designated for that purpose
  • Any unlawful act or behavior that violates venue rules or instructions from Conference staff
  • Unauthorized photography, recording, or streaming of sessions marked as confidential

Expected Behavior

  • All Conference participants are expected to:
  • Treat all participants with respect and consideration, refraining from discriminatory or otherwise inappropriate behavior and speech
  • Be mindful of your surroundings and your fellow participants; alert Conference staff if you notice a dangerous situation or if you or someone else is in distress
  • Comply with all requests from Conference staff and venue personnel
  • Respect the intellectual property and confidentiality designations of all sessions and materials

Reporting

If someone makes you or anyone else feel unsafe or unwelcome, please report it to a member of the Conference staff as soon as possible. Staff are available at the registration desk at the main entrance throughout the Conference.

If you experience or witness a life-threatening emergency, contact local authorities immediately:

  • United States (San Francisco): 911
  • United Kingdom (London): 999
  • Japan (Tokyo): 110 (police) / 119 (ambulance and fire)

Code of Conduct violations reduce the value and safety of the Conference for everyone. You can make a report personally or anonymously.

If you witness a violation and feel comfortable doing so, you may let the person know that their behavior is inappropriate and ask them to stop. If the behavior continues, or if you are uncomfortable speaking directly:

  • Contact Conference staff as soon as possible, in person at the registration desk or by email at codewithclaude@regsvc.com
  • A staff member will immediately address the issue and take appropriate further action

When taking a personal report, our staff will ensure you are safe and cannot be overheard. We may involve other Conference staff to ensure your report is handled properly. Once you are safe, we will ask you to tell us what happened. We will handle your report as respectfully as possible. You are welcome to bring someone with you for support. You will not be asked to confront anyone, and we will not disclose your identity to the individual involved or to other attendees.

Our team can assist you to:

  • Contact venue security, local law enforcement, or local support services
  • Provide an escort or other assistance to help you feel safe for the remainder of the Conference
  • We value your presence and appreciate your attendance at Code with Claude.

Sponsor Obligations

Sponsors are subject to this Code of Conduct. In particular, sponsors and their staff must not use sexualized images, activities, or other material at any Conference-associated booth, session, or event. Sponsor representatives are expected to conduct themselves professionally at all times consistent with this Code of Conduct.

Anthropic Staff Obligations

Anthropic event organizers and staff will not use sexualized clothing, uniforms, or costumes, or otherwise create a sexualized environment. Anthropic staff are held to the same standard as all other Conference participants under this Code of Conduct.

Enforcement

Anyone asked to stop any harassing behavior or Code of Conduct violation must do so immediately. If a participant engages in unacceptable behavior, Conference organizers may take any action they deem appropriate, up to and including a formal warning, removal from the Conference without refund, or notification of and engagement with local law enforcement.

Anthropic reserves the right to remove any attendee from the Conference for violations of this Code of Conduct or the Conference Terms & Conditions, without refund.

Photography and Recording

By attending the Conference, attendees consent to being photographed, filmed, and/or recorded by Anthropic or its designated representatives for marketing, promotional, and educational purposes, as set out in the Conference Terms & Conditions. Attendees may take photographs of the Conference for personal, non-commercial use only. Photography or recording for commercial purposes requires prior written consent from Anthropic.

Certain sessions will be designated as confidential or no-recording. These sessions will be clearly marked. Attendees must comply with these designations. Harassing photography or recording of any attendee without their consent is strictly prohibited.

Contact

For questions about this Code of Conduct or to report a concern, contact us at codewithclaude@regsvc.com.

This Code of Conduct forms part of the Code with Claude Terms & Conditions. Capitalized terms not defined herein have the meanings given to them in the Terms & Conditions.

Prohbited items

  • Weapons of any kind, including replicas
  • Firearms or any device designed to launch a projectile
  • Explosives, fireworks, or hazardous materials
  • Stun guns, Tasers, mace, pepper spray, or similar devices
  • Illegal substances or drug-related items
  • Alcohol not purchased or served by the venue
  • Aerosol containers such as spray paint or air horns
  • Laser pointers or laser-equipped devices
  • Signs, banners, flags, handouts, or materials intended for demonstration or distribution
  • Adhesives, including glue or bonding agents
  • Handcuffs, zip ties, chains, or other restraint-type items
  • Megaphones, portable speakers, horns, whistles, or other noise-making devices
  • Drones or unmanned aircraft
  • Bicycles, skateboards, skates, or motorized recreational devices (accessibility mobility devices are permitted)
  • Inflatable items such as balloons or beach balls
  • Clothing or items displaying offensive language or images.
Code of conduct — Code w/ Claude 2026