Code with Claude London — May 19, 2026
19 May 2026
London
That's a wrap on London. Watch the recordings and catch everything you missed.
Watch recordings
Pick a track and watch the talks, as fresh as the day they were presented.
Showing 9 of 24 recordings
Opening keynote Angela Jiang, Anthropic Boris Cherny, Anthropic Cat Wu, Anthropic Katelyn Lesse, Anthropic Lisa Crofoot, Anthropic
What's new in Claude Code Ralph Ramos, Anthropic
Memory and dreaming for self-learning agents Ravi Trivedi, Anthropic
Picking the right model Lucas Smedley, Anthropic
Coding is no longer the constraint: Scaling devex to teams and agents at Spotify Niklas Gustavsson, Spotify
Designing with Claude: From prompt to production Dan Cary, Anthropic
Beyond the basics with Claude Code Daisy Hollman, Anthropic
How to get to production faster with Claude Managed Agents Michael Cohen, Anthropic Harrison Stall, Anthropic
From one person to 80: Scaling a hypergrowth engineering org with Claude Code Gabriel Grinberg, Base44 Yoav Orlev, Base44