Code with Claude London: Extended — May 20, 2026

20 May 2026

London

To meet demand, a second event just for independent developers and early-stage founders: founder stories, builder deep-dives, and laptops-open workshops from our Applied AI team. Code with Claude is where you hear what's new. Extended is where you see it in the wild.

In-person applications are now closed. Applicants will be notified of their status in early April.

Founder stage

When anyone can build, the founder's edge is knowing what to build and sticking with it. Sit in with founders and technical leaders from startups built on Claude as they walk through the bets they made, the road from prototype to first revenue, and the judgement calls they’ve made.

Builder stage

You don't need a CS degree or an engineering team to ship real software anymore. You need a problem you understand and the will to solve it. We’ll see working demos, real code, the techniques behind each.

Workshops

Join the same hands-on sessions Anthropic uses to train its own technical staff, adapted for you. Ship your first managed agent, give it memory, write evals that move the score, compose multi-agent systems, then put it all to the test in a live agent battle.

Demos and office hours run all day. Drop by for a demo between sessions. Sign up in advance for office hours. All times in British Summer Time (BST).

08:00AM – 09:30AM
Check-in and breakfast
09:30 – 09:45
Community general session
(Founder stage)
·
Boris Cherny
Anthropic
10:00 – 10:30
Teaching agents to learn from your team
(Founder stage)
·
Petra Donka
Warp
How I used Claude Code to build an AI road appraisal tool
(Builder stage)
·
Philip Kyeyune Kazibwe
Centre for Infrastructure
10:00 – 10:45
How we Claude Code
(Workshop)
·
Arnaud Doko
Anthropic
10:45 – 11:15
Personality goes a long way: Thinking like a writer to make better agents
(Founder stage)
·
Max Tatton-Brown
Orbit / Claude Code Curious
When code is a commodity, what actually matters in product development?
(Builder stage)
·
Jacob Langvad Nilsson
Applied Futures
11:00 – 11:45
Ship your first Managed Agent
(Workshop)
·
Isabella He
Anthropic
12:00 – 12:45
Agents that remember
(Workshop)
·
Kevin Chen
Anthropic
12:00PM – 13:20PM
Lunch
13:00 – 13:45
13:20 – 13:50
I built an entire music tech company with Claude
(Founder stage)
·
Asep Bagja Priandana
Nanas Sound
14:50 – 15:20
Fighting financial crime with Claude Cowork
(Founder stage)
·
Stefano Amorelli
Qonto
15:00 – 15:45
Agent Battle: Mine the most diamonds in 45 minutes
(Workshop)
·
Ben Lehrburger
Anthropic
15:35 – 16:05
Running every layer of two businesses with Claude Code
(Founder stage)
·
Kevin Collins
echofold.ai / fractium.ai
Where code meets court: AI at the legal-technical frontier
(Builder stage)
·
Olly Cobb
Solve Intelligence
15:45PM – 18:00PM
Closing reception

Boris Cherny headshot

Boris Cherny

Head of Claude Code

Anthropic

Angela Jiang headshot

Angela Jiang

Head of Product

Claude Platform, Anthropic

Cat Wu headshot

Cat Wu

Head of Product

Claude Code, Anthropic

19 May

Demand to attend Code with Claude in-person far exceeded our expectations. To be able to give more people access to the event experience, we added a second day just for independent developers and early-stage founders.

Code with Claude is designed for software developers, engineers, and technical leaders who are building with AI. Whether you're just getting started with Claude or are an experienced builder, you'll find sessions tailored to your level.

Space is limited. Given the demand for in-person attendance at Code with Claude, invites to Code with Claude: Extended were made to existing applicants.

Code with Claude: Extended will not be livestreamed. Sessions will be recorded and made publicly available after the event.

No, in-person attendance is free.