Build with Claude

You've got a M5Stack Cardputer, a cable, and Claude Code. Tell Claude what to build (a magic 8-ball that answers when you shake it? A pocket weather report? A pixel pet that wiggles while Claude's thinking?). Claude will write the code and flash it over.

Try it out, then come back and make something else.

Instructions

For step-by-step details, see the full README in the GitHub repo.

  1. Download the project files from the GitHub repo. Get the full suite of pre-made projects, dependencies, and the Claude Code skill.

  2. Plug your Cardputer into your laptop with the USB-C cable.

  3. Open Claude Code and point it to the downloaded folder.

  4. Follow the on-screen prompts to flash the projects onto your Cardputer.

  5. Explore the projects on your device, then use Claude Code to iterate, extend, or build something new.

Makers Station — Code w/ Claude 2026