Code with Claude San Francisco — May 6, 2026
May 6, 2026
San Francisco, CA
That's a wrap on SF. Watch the recordings and catch everything you missed.
Watch recordings
Pick a track and watch the talks, as fresh as the day they were presented.
Showing 9 of 19 recordings
Opening keynoteAmi Vora, AnthropicDianne Penn, AnthropicAngela Jiang, AnthropicKatelyn Lesse, AnthropicCat Wu, AnthropicBoris Cherny, Anthropic
What's new in Claude CodeDickson Tsai, Anthropic
Memory and dreaming for self-learning agentsMahesh Murag, Anthropic
Caching, harnesses, and advisors: Building on Claude at GitHub scaleMario Rodriguez, GitHubBrad Abrams, Anthropic
The expanding toolkitLucas Gonzalez, Anthropic
How to get to production faster with Claude Managed AgentsJess Yan, AnthropicLance Martin, Anthropic
A conversation with Dario Amodei & Daniela AmodeiDario Amodei, AnthropicDaniela Amodei, AnthropicAmi Vora, Anthropic
Live coding session with Boris Cherny and Jarred SumnerBoris Cherny, AnthropicJarred Sumner, Anthropic
Building with Claude Managed Agents and Asana AI teammatesArnab Bose, Asana