Code with Claude: Extended San Francisco — May 7, 2026

May 7, 2026

San Francisco, CA

To meet demand, a second event just for independent developers and early-stage founders: founder stories, builder deep-dives, and laptops-open workshops from our Applied AI team. Code with Claude is where you hear what's new. Extended is where you see it in the wild.

Founder stage

When anyone can build, the founder's edge is knowing what to build and sticking with it. Sit in with founders and technical leaders from startups built on Claude as they walk through the bets they made, the road from prototype to first revenue, and the judgement calls they’ve made.

Builder stage

You don't need a CS degree or an engineering team to ship real software anymore. You need a problem you understand and the will to solve it. We’ll see working demos, real code, the techniques behind each.

Workshops

Join the same hands-on sessions Anthropic uses to train its own technical staff, adapted for you. Ship your first managed agent, give it memory, write evals that move the score, compose multi-agent systems, then put it all to the test in a live agent battle.

Demos and office hours run all day. Drop by for a demo between sessions. Sign up in advance for office hours. All times in Pacific Time (PT).

08:00AM – 09:00AM
Check-in and breakfast
09:30AM – 09:45AM
Community general session
·
Boris Cherny
Anthropic
10:00AM – 10:30AM
Morning break
10:00AM – 10:30AM
Do agents dream of data models?
·
Caitlin Colgrove
Hex
Claude and Sol the trophy tomato
·
Martin DeVido
AutonCorp
10:00AM – 10:45AM
How we Claude Code
(Workshop)
·
Thariq Shihipar
Anthropic
11:00AM – 11:45AM
Ship your first Managed Agent
(Workshop)
·
Gagan Bhat
Anthropic
11:30AM – 12:00PM
Building AI-native: What three founders bet on and what they'd change
·
Varun Anand
Clay
Madhav Jha
Emergent
Shain Noor
CFO Silvia (ProCap Financial)
Lauren Reeder
Sequoia Capital
Evals for subjective, stateful agents
·
Yikai Zhu
Descript
Ajay Arasanipalai
Descript
12:30PM – 02:00PM
Lunch
12:00PM – 12:45PM
Agents that remember
(Workshop)
·
Tina Vachovsky
Anthropic
01:00PM – 01:45PM
02:00PM – 02:45PM
02:05PM – 02:35PM
03:00PM – 03:45PM
03:35PM – 04:05PM
Claude & the self-driving company
·
Nicolai Ouporov
Fleet AI
04:00PM – 06:00PM
Closing reception

Boris Cherny headshot

Boris Cherny

Head of Claude Code

Anthropic

Angela Jiang headshot

Angela Jiang

Head of Product

Claude Platform, Anthropic

Cat Wu headshot

Cat Wu

Head of Product

Claude Code, Anthropic

May 6

Demand to attend Code with Claude in-person far exceeded our expectations. To be able to give more people access to the event experience, we added a second day just for independent developers and early-stage founders.

Code with Claude is designed for software developers, engineers, and technical leaders who are building with AI. Whether you're just getting started with Claude or are an experienced builder, you'll find sessions tailored to your level.

Space is limited. Given the demand for in-person attendance at Code with Claude, invites to Code with Claude: Extended were made to existing applicants.

Code with Claude: Extended will not be livestreamed. Sessions will be recorded and made publicly available after the event.

No, in-person attendance is free.