Code with Claude Tokyo — June 10, 2026

10 June 2026

Tokyo

Join us for a day of hands-on workshops, live demos of new capabilities, and conversations with the teams behind Claude.

Research

What today's models can do and where they're headed, from the Anthropic researchers and engineers building them.

Claude Platform

How teams build production-grade agents on the Claude Platform, from the engineers behind it and the companies shipping with it.

Claude Code

How teams run Claude Code at scale. Long-horizon tasks, multi-repo work, parallel agents, and the infrastructure around them.

Demos and office hours run all day. Drop by for a demo between sessions. Sign up in advance for office hours. All times in Japan Standard Time (JST).

A note on language. Sessions run primarily in English with some in Japanese (marked on the agenda), and live simultaneous interpretation is available in both directions throughout the event. Office hours are held in English.

08:00 – 09:00
Check-in and breakfast
09:00 – 10:00
Opening keynote
·
(Main stage)
·
Angela Jiang
Anthropic
Cat Wu
Anthropic
Dianne Penn
Anthropic
Katelyn Lesse
Anthropic
10:00 – 10:30
Morning break
10:30 – 11:00
What's new in Claude Code
·
(
Main stage
)
·
Charmaine Lee
Anthropic
Memory and dreaming for self-learning agents
·
(
Breakout stage
)
·
Mahesh Murag
Anthropic
10:30 – 11:15
Picking the right model
·
(
Workshop
)
·
Rodrigo Olivares
Anthropic
11:15 – 11:45
The expanding toolkit
·
(
Breakout stage
)
·
Jake Dejno
Anthropic
11:30 – 12:15
Beyond the basics with Claude Code
·
(
Workshop
)
·
Sosuke Suzuki
Anthropic
12:00 – 12:30
How to get to production faster with Claude Managed Agents
·
(
Main stage
)
·
Jess Yan
Anthropic
Michael Cohen
Anthropic
Yusuke Kaji
Rakuten Group, Inc.
From "AI-assisted" to "AI-delegated": Redesigning the development process to standardize AI across the org
·
(
Breakout stage
 // presented in Japanese
)
·
Kohei Noguchi
CyberAgent, Inc. / MG-DX Inc.
12:30 – 14:00
Lunch
12:30 – 13:15
Stop babysitting your agents
·
(
Workshop
)
·
Sid Bidasaria
Anthropic
13:30 – 14:15
AI with Claude on AWS: From code to orchestration
·
(
Workshop
 // presented in Japanese
)
·
Kazuya Iwami
AWS
13:50 – 14:20
Rakuten's AI-nization: Autonomy × empowerment
·
(
Main stage
 // presented in Japanese
)
·
Yusuke Kaji
Rakuten Group, Inc.
The thinking lever
·
(
Breakout stage
)
·
Donny Greenberg
Anthropic
14:30 – 15:15
14:35 – 15:05
Building an AI-native engineering organization at Mizuho
·
(
Main stage
 // presented in Japanese
)
·
Kentaro Someya
Mizuho Financial Group, Inc.
Tatsuto Fujii
Mizuho Financial Group, Inc.
Running an AI-native engineering org
·
(
Breakout stage
)
·
Fiona Fung
Anthropic
15:20 – 15:50
The capability curve
·
(
Main stage
)
·
Theo Chu
Anthropic
Rebuilding SaaS for AI: Where the done-for-you experience finally began
·
(
Breakout stage
 // presented in Japanese
)
·
Ryu Yokoji
freee K.K.
15:30 – 16:15
Build AI agents using Claude in Microsoft Foundry
·
(
Workshop
 // presented in Japanese
)
·
Madoka Chiyoda
Microsoft
Nobu Tanahashi
Microsoft
16:05 – 16:35
How NRI picks models with business-task benchmarks: A continuous eval loop for enterprise adoption
·
(
Main stage
 // presented in Japanese
)
·
Yuki Kitamura
Nomura Research Institute, Ltd.
Building with Claude on Google Cloud
·
(
Breakout stage
 // presented in Japanese
)
·
Ivan Nardini
Google Cloud
Kaz Sato
Google Cloud
16:30 – 17:15
Build a proactive agent workflow with Claude Code
·
(
Workshop
)
·
Ash Prabaker
Anthropic
Christian Ryan
Anthropic
16:50 – 17:20
Getting more out of the Claude Platform
·
(
Main stage
)
·
Brad Abrams
Anthropic
Rod Howarth
Anthropic
Toward human-on-the-loop: How Mercari is transforming our software development into AI-native
·
(
Breakout stage
 // presented in Japanese
)
·
Yu Nakai
Mercari, Inc.
17:30 – 18:15
The prompting playbook
·
(
Workshop
)
·
Hannah Moran
Anthropic
17:35 – 18:05
The democratization of software development, and the future of the Japanese community
·
(
Main stage
 // presented in Japanese
)
·
Junichiro Tsuji
Anthropic
18:00 – 20:00
Evening reception

Angela Jiang headshot

Angela Jiang

Head of Product

Claude Platform, Anthropic

Cat Wu headshot

Cat Wu

Head of Product

Claude Code, Anthropic

11 June

Code with Claude is a series of developer events hosted by Anthropic. Join us for a day of hands-on workshops, live demos of new capabilities, and conversations with the teams behind Claude.

Code with Claude is designed for software developers, engineers, and technical leaders who are building with AI. Whether you're just getting started with Claude or are an experienced builder, you'll find sessions tailored to your level.

Space is limited. Applications are now closed and accepted attendees will be notified via email in early April.

Yes, the San Francisco (May 6), London (19 May) and Tokyo (10 June) events will be livestreamed. Register now for access and we'll send you details closer to the event.

No, both in-person attendance and the livestream access are free.