Code with Claude Tokyo: Extended — June 11, 2026

11 June 2026

Tokyo

To meet demand, a second event just for independent developers and early-stage founders: founder stories, builder deep-dives, and laptops-open workshops from our Applied AI team. Code with Claude is where you hear what's new. Extended is where you see it in the wild.

Founder stage

When anyone can build, the founder's edge is knowing what to build and sticking with it. Sit in with founders and technical leaders from startups built on Claude as they walk through the bets they made, the road from prototype to first revenue, and the judgement calls they’ve made.

Builder stage

You don't need a CS degree or an engineering team to ship real software anymore. You need a problem you understand and the will to solve it. We’ll see working demos, real code, the techniques behind each.

Workshops

Join the same hands-on sessions Anthropic uses to train its own technical staff, adapted for you. Ship your first managed agent, give it memory, write evals that move the score, compose multi-agent systems, then put it all to the test in a live agent battle.

Demos and office hours run all day. Drop by for a demo between sessions. Sign up in advance for office hours. All times in Japan Standard Time (JST).

A note on language. Sessions run primarily in English with some in Japanese (marked on the agenda), and live simultaneous interpretation is available in both directions throughout the event. Office hours are held in English.

08:30 – 09:30
Check-in and breakfast
09:30 – 09:45
Community general session
·
(Founder stage)
·
Boris Cherny
Anthropic
10:00 – 10:30
Building AI-native across industries with NTT, Mizuho and Mercari
·
(
Founder stage
)
·
Carlos Donderis
Mercari
Takashi Ebihara
NTT Inc
Tatsuto Fujii
Mizuho Financial Group, Inc.
What happens when domain experts can finally build
·
(
Builder stage
)
·
Jason Tangen
University of Queensland
10:00 – 10:45
How we Claude Code
·
(
Workshop
)
·
Jason Schwartz
Anthropic
11:00 – 11:45
Ship your first Managed Agent
·
(
Workshop
)
·
Koki Yoshida
Anthropic
11:30 – 12:00
How to integrate Claude into your daily life
·
(
Builder stage
 // presented in Japanese
)
·
Yuta Hayashi
Determinant, Inc.
12:00 – 12:45
Agents that remember
·
(
Workshop
)
·
Sam Jiang
Anthropic
11:45 – 13:30
Lunch
13:00 – 13:45
13:15 – 13:45
The last mile is the spec
·
(
Founder stage
 // presented in Japanese
)
·
Hitoshi Tsuyuki
Tsukumo Labs Inc.
Sumiki Hori
Tsukumo Labs Inc.
Same model, three different worlds: Japan, India, Australia
·
(
Builder stage
)
·
Jason Bigman
Anthropic
Rye Smith
Spruik Co.
Sumeet Doshi
HaemoLink
Yuta Hayashi
Determinant, Inc.
14:00 – 14:30
Code less, query more with sub-agents and data
·
(
Founder stage
 // presented in Japanese
)
·
Kenta Yamamoto
primeNumber Inc.
14:00 – 14:45
14:45 – 15:15
15:00 – 15:45
Agent Battle: Mine the most diamonds in 45 minutes
·
(
Workshop
)
·
Liam Plambeck
Anthropic
15:30 – 16:00
Rewriting Bun in Rust
·
(
Founder stage
)
·
Jarred Sumner
Anthropic
15:45 – 18:00
Closing reception

Boris Cherny headshot

Boris Cherny

Head of Claude Code

Anthropic

Angela Jiang headshot

Angela Jiang

Head of Product

Claude Platform, Anthropic

Cat Wu headshot

Cat Wu

Head of Product

Claude Code, Anthropic

10 June

Demand to attend Code with Claude in-person far exceeded our expectations. To be able to give more people access to the event experience, we added a second day just for independent developers and early-stage founders.

Code with Claude is designed for software developers, engineers, and technical leaders who are building with AI. Whether you're just getting started with Claude or are an experienced builder, you'll find sessions tailored to your level.

Space is limited. Given the demand for in-person attendance at Code with Claude, invites to Code with Claude: Extended were made to existing applicants.

Code with Claude: Extended will not be livestreamed. Sessions will be recorded and made publicly available after the event.

No, in-person attendance is free.

Code with Claude: Extended Tokyo — June 11, 2026